# shopping-agent/core (package `shopping_agent`)

Everything the shopping agent's three paths agree on. The turn loops live in
`../runtime-messages-api/` and `../runtime-agent-sdk/`; the hosted path's server is in
`../managed-agents/`. A deployment implements `StorefrontBackend` and constructs a
`ShoppingAgentConfig`; the rest is consumed as is. [`docs/backends.md`](../../docs/backends.md) covers mapping a catalog
with options and variants onto `Product`.

| Module | Holds |
|---|---|
| `types.py` | Products (a family record's `options`, its `variants` with `option_values` and `variant_of`), cart, orders, policies, disclosures, `ShoppingSessionContext`, `ShoppingSessionState` |
| `backend.py` | `StorefrontBackend`: 11 required methods, plus `get_account_context`, `get_disclosure`, and `checkout_handoff`; `NotOffered` (one item or seller not served) and `Unavailable` (in the catalog, out of stock) |
| `config.py` | `ShoppingAgentConfig`: capabilities and domain rules, the `enable_*` system switches, cart caps, grounding lexicons |
| `prompt.py` | `build_static_system` (cached) and `build_dynamic_context` (fenced, per request) |
| `tools/registry.py` | The tool contracts, in a fixed order |
| `tools/presentation.py` | Payload schemas for the built-in presentation tools |
| `enrichment.py` | The built-in components joined to session records; partial payloads while streaming |
| `gates.py` | Cart provenance, the options hold (a family is added as one of its variants), quantity caps, the per-session write lock |
| `grounding.py` | The policy, order, and catalog grounding rules, for the earlier models |
| `serialization.py` | The payloads read tools return |
| `fencing.py`, `memory.py` | The `storefront_data` fence and the extraction prompt |
| `executor.py` | `ShoppingToolExecutor`: one handler per tool over the shared frame; subclassed and passed on as `executor_class` |

Tests: `pytest shopping-agent/core/tests`.
